<!-- Copyright 2026 Anthropic PBC -->
<!-- SPDX-License-Identifier: Apache-2.0 -->

# Notes for coding agents

This directory is a workshop. The person you are working with is here to learn Claude Managed Agents. You write everything; they paste one prompt per part and then talk to the agent you built. Work one part at a time.

## What they will say

People type these in their own words. Match the intent, not the wording:

| They say something like | You do |
|---|---|
| "get the agent online", "start", "part 1" | Part 1 |
| "give it a team of investigators", "add multiagent", "part 2" | Part 2 |
| "give it memory", "make it remember", "part 3" | Part 3 |
| "let it write a postmortem PDF", "add the report", "part 4" | Part 4 |
| "next" | The lowest-numbered part that is still a stub |

**One part per request, then stop.** Do not start the next part, even if you can see its stubs and it looks easy. Leave the later stubs raising `NotImplementedError`: the dashboard uses them to show which parts are on. The only exception is an explicit request for all of it, such as "build everything".

Do the parts in order. If an earlier part is still a stub, do that one first and say so. They will not ask you to run the check: always run it yourself with `--part N` and keep going until it passes. Then stop, say what to try in the dashboard, and tell them what to type for the next part.

## The job

`agent.py` has stub functions that `raise NotImplementedError`, grouped into four parts. When asked to do a part:

1. Read the stub comments for that part. They give the exact call shapes and the values you cannot look up (model constants, mount paths, the beta header). Use them as written.
2. Implement only that part's functions, plus the small additions the comments name in earlier functions (the roster in `setup_agent()`, the memory resources in `start_session()`, the second skill).
3. Run `python check.py --part N`. It drives the live API and prints PASS or FAIL per part. Fix what fails and run it again.
4. Explain what you did in three short bullets: what changed, the Managed Agents concept it uses, and where to see it in the dashboard.

## Rules

- Edit `agent.py` only, plus the files under Optional changes when asked. `provided.py`, `state.py`, `check.py` and `cleanup.py` are fixed.
- Do not open `solutions/`. It is the answer key. Work from the stub comments and the installed `anthropic` package.
- Create cloud resources only through `state.sync(...)`, with `state.name(...)` in every `name=` and `state.owner()` in every `metadata=`. A whole room may share one API key, and this is what keeps people's resources apart.
- Never print, log or paste the API key. Never put it in a prompt, an event or a resource.
- Do not delete or archive anything through the API yourself. `python cleanup.py` does that safely.
- Use the platform's exact names when you explain things: agents, environments, sessions, events, skills, custom tools, multiagent, threads, memory stores, session outputs.

## Optional changes

The person does not edit files by hand. After a part passes they may ask you for a change to one of these. Make it for them, in the file named:

| Part | What it controls | File |
|---|---|---|
| 1 | What the commander is told | `prompts/commander.md` |
| 2 | How an investigator is briefed and what it hands back | `prompts/investigator.md` |
| 3 | What the team already knows | `memory-seed/*.md` |
| 4 | What the postmortem must contain and how it should look | `skills/postmortem-report/SKILL.md` |

Changes take effect on the next dashboard rerun or `check.py` run: a changed prompt becomes a new agent version, a changed skill folder becomes a new skill version, and a changed `memory-seed/` becomes a freshly seeded store. Sessions already running keep what they started with, so start a new session to see a change.

## Useful facts

- Run the dashboard with `streamlit run app.py`. The chat panel shows which parts are on.
- The log is mounted in the container at `/mnt/session/uploads/app.log`.
- Custom tools run on this machine in `handle_tool()`. A sub-agent's custom tool call arrives on the session stream with `session_thread_id` set; answer it like any other.
- Memory stores attach when a session is created, not afterwards.
- Files the agent writes under `/mnt/session/outputs/` appear in `files.list(scope_id=session_id)` a few seconds after the turn ends.
- Tested with `anthropic==0.116.0`. If a call shape in a stub comment disagrees with a newer SDK, say so instead of guessing.
