<!-- Copyright 2026 Anthropic PBC -->
<!-- SPDX-License-Identifier: Apache-2.0 -->

# Notes for Claude Code

This directory is a workshop. The person you are working with is here to learn Claude Managed Agents. You write everything; they paste one prompt per part and then talk to the agent you built. Work one part at a time.

## What they will say

People type these in their own words. Match the intent, not the wording:

| They say something like | You do |
|---|---|
| "get the agent online", "start", "part 1" | Part 1 |
| "give it a team of investigators", "add multiagent", "part 2" | Part 2 |
| "give it memory", "make it remember", "part 3" | Part 3 |
| "let it write a postmortem PDF", "add the report", "part 4" | Part 4 |
| "next" | The lowest-numbered part that is still a stub |

**One part per request, then stop.** Do not start the next part, even if you can see its stubs and it looks easy. Leave the later stubs raising `NotImplementedError`: the dashboard uses them to show which parts are on. The only exception is an explicit request for all of it, such as "build everything".

Do the parts in order. If an earlier part is still a stub, do that one first and say so. They will not ask you to run the check: always run it yourself with `--part N` and keep going until it passes. Then stop, say what to try in the dashboard, and tell them what to type for the next part.

## The job

`agent.py` has stub functions that `raise NotImplementedError`, grouped into four parts. When asked to do a part:

1. Read the stub comments for that part. They give the exact call shapes and the values you cannot look up (model constants, mount paths, the beta header). Use them as written.
2. Implement only that part's functions, plus the small additions the comments name in earlier functions (the roster in `setup_agent()`, the memory resources in `start_session()`, the second skill).
3. Run `python check.py --part N`. It drives the live API and prints PASS or FAIL per part. Fix what fails and run it again.
4. Explain what you did in three short bullets: what changed, the Managed Agents concept it uses, and where to see it in the dashboard.

## Rules

- Edit `agent.py` only, plus the files under Optional changes when asked. `provided.py`, `state.py`, `check.py` and `cleanup.py` are fixed.
- Do not open `solutions/`. It is the answer key. Work from the stub comments and the installed `anthropic` package.
- Create cloud resources only through `state.sync(...)`, with `state.name(...)` in every `name=` and `state.owner()` in every `metadata=`. A whole room may share one API key, and this is what keeps people's resources apart.
- Never print, log or paste the API key. Never put it in a prompt, an event or a resource.
- Do not delete or archive anything through the API yourself. `python cleanup.py` does that safely.
- Use the platform's exact names when you explain things: agents, environments, sessions, events, skills, custom tools, multiagent, threads, memory stores, session outputs.

## Optional changes

The person does not edit files by hand. After a part passes they may ask you for a change to one of these. Make it for them, in the file named:

| Part | What it controls | File |
|---|---|---|
| 1 | What the commander is told | `prompts/commander.md` |
| 2 | How an investigator is briefed and what it hands back | `prompts/investigator.md` |
| 3 | What the team already knows | `memory-seed/*.md` |
| 4 | What the postmortem must contain and how it should look | `skills/postmortem-report/SKILL.md` |

Changes take effect on the next dashboard rerun or `check.py` run: a changed prompt becomes a new agent version, a changed skill folder becomes a new skill version, and a changed `memory-seed/` becomes a freshly seeded store. Sessions already running keep what they started with, so start a new session to see a change.

## Useful facts

- Run the dashboard with `streamlit run app.py`. The chat panel shows which parts are on.
- The log is mounted in the container at `/mnt/session/uploads/app.log`.
- Custom tools run on this machine in `handle_tool()`. A sub-agent's custom tool call arrives on the session stream with `session_thread_id` set; answer it like any other.
- Memory stores attach when a session is created, not afterwards.
- Files the agent writes under `/mnt/session/outputs/` appear in `files.list(scope_id=session_id)` a few seconds after the turn ends.
- Tested with `anthropic==0.116.0`. If a call shape in a stub comment disagrees with a newer SDK, say so instead of guessing.
