<!-- Copyright 2026 Anthropic PBC -->
<!-- SPDX-License-Identifier: Apache-2.0 -->

# Ship Your First Managed Agent

> **Workshop sample.** Not maintained and not accepting contributions.

> **It's 2am. Three pages fire inside half an hour.**
> Inventory is slow. Checkout is slower. Cart is throwing errors.
> Three services, one on-call, and no idea yet whether this is one problem or three.
>
> This workshop builds the agent team that works it out and hands you the postmortem.

A working on-call dashboard for a fictional e-commerce stack. Metrics, Logs and Deploys run out of the box from mock data. There is an **SRE Agent** panel on every page, and it is offline. Bringing it online is the workshop.

Each check and each question to the agent takes one to three minutes, because `check.py` runs the real agent against the live API.

You do it in four parts on [Claude Managed Agents](https://platform.claude.com/docs/en/managed-agents/overview). Claude Code writes all of it. You paste one prompt per part, then talk to the agent you just built. There is nothing to type by hand.

| Part | You add | What you see |
|---|---|---|
| 1 | One agent with a runbook skill and custom tools | It finds the root cause of one page |
| 2 | Multiagent: an incident commander and an investigator per page | Three threads working in parallel |
| 3 | Memory stores: team history and the agent's own notebook | It recognises patterns and follows team conventions |
| 4 | File output: a postmortem PDF | A download button in the dashboard |

## Setup

You need Python **3.10+**, [Claude Code](https://claude.com/claude-code) and an Anthropic API key. In a workshop, the organiser gives you the key.

```bash
git clone https://github.com/anthropics/cwc-workshops
cd cwc-workshops/ship-your-first-managed-agent

python -m venv .venv
source .venv/bin/activate          # Windows: .venv\Scripts\activate

pip install -r requirements.txt
cp .env.example .env               # then put the ANTHROPIC_API_KEY in .env

python data/generate_log.py        # writes data/app.log (74k lines, not in git)
streamlit run app.py
```

The dashboard opens at `localhost:8501`. Click around: Metrics, Logs and Deploys all work. The SRE Agent panel says *"agent offline"*.

Now open Claude Code in this directory, in a second terminal.

## Part 1: one agent (10 min)

Type into Claude Code, in your own words if you like:

```
get the agent online
```

Claude fills in eight functions: an **environment**, the uploaded log, a **skill**, the **agent**, a **session**, the **event** stream loop, the **custom tool** handlers and session delete.

When the check passes, reload the dashboard, click **+** for a new session and ask:

> What caused the checkout latency spike?

Watch the tool calls. `sandbox` calls run in the agent's cloud container. `local` calls run on your laptop, in `handle_tool()`.

**Optional, also a prompt for Claude Code:**

```
make the commander end every answer with a one-line status for an exec
```

Then start a new session and ask again. The agent ID stays the same; you just published version 2.

## Part 2: multiagent (15 min)

One agent can work one page. Three pages at once need a team.

```
give it a team of investigators
```

Claude adds a second agent, the investigator, and puts it on the commander's roster. Start a new session and say:

> Three pages are open. Run the incident.

The commander opens one **thread** per page. Each thread is an investigator with its own context and its own model setting, sharing one container. Their custom tool calls arrive on the same stream as the commander's. When they report back, the commander compares root causes.

Before moving on, start one more session and give it the same three pages. It starts from zero and does all the work again. Sessions share nothing with each other yet. Part 3 fixes that.

**Optional, also a prompt for Claude Code:**

```
have each investigator rate its confidence from 1 to 5
```

Then start a new session and ask again.

## Part 3: memory stores (12 min)

Every session so far started from nothing. The team knows things: which services share a database, what the noisy log lines are, what happened last time.

```
give it memory
```

Claude creates two **memory stores** and mounts both into the session:

- **team history**, read-only, seeded from `memory-seed/`
- **the agent's notebook**, read-write, empty to start

Start a new session (memory attaches when a session is created) and run the incident again. Then open the **Memory** page: the notebook now has notes the agent wrote, with a version history showing which session wrote them.

Now start one more session and give it the same three pages. This time the commander starts from its own notes. Sometimes it answers straight from them in under a minute; sometimes it sends the investigators back out to re-check what the notes say.

**Optional, also a prompt for Claude Code:**

```
teach the team memory a new convention: every postmortem ends with a line on customer impact
```

Then start a new session and ask again. The agent follows the new convention.

## Part 4: file output (10 min)

```
let it write a postmortem PDF
```

Claude attaches a second skill, `postmortem-report`, and implements the download. The skill only says what a postmortem must contain. The agent writes and runs its own code in the sandbox to build the PDF, with charts it computes from the log. Ask:

> Write the postmortem PDF.

Anything the agent writes under `/mnt/session/outputs/` comes back through the Files API. A download button appears under the chat.

**Optional, also a prompt for Claude Code:**

```
make the postmortem open with a one-page exec summary
```

Then start a new session and ask again. Nobody touches layout code: the agent rewrites its own. Editing the folder publishes a new version of the skill.

## The incidents (spoilers)

<details>
<summary>What actually happened</summary>

| Page | Fired | Root cause |
|---|---|---|
| INC-2276 inventory p99 latency | 14:16:05 | Deploy `c81d4e7` at 14:12:40 removed the cache on a heavy SKU lookup |
| INC-2277 checkout p99 latency | 14:36:07 | Deploy `a3f9c21` at 14:31:18 turned one batched query into an N+1 |
| INC-2278 cart error rate | 14:43:30 | No cart change. Checkout's N+1 saturated `db-primary`, which cart shares |

Three pages, two root causes. The evidence is spread across:

- `app.log`: 74,000 lines of JSON logs the agents grep in their sandbox
- `metrics.json`, `deploys.json`, `diffs/`: what the custom tools return. These handlers run on your machine, not in the cloud.

There is also a decoy: auth errors at 14:15 that fix themselves.

</details>

## Sharing one API key

A workshop room usually shares one key, so everything this app creates is kept apart by name:

- The first run gives you a handle such as `ada-4f2c`, saved in `.sre-state.json`. Set `SRE_HANDLE` in `.env` to choose your own.
- Every agent, environment, skill and memory store has your handle in its name. Where the API accepts metadata, it is tagged with your handle too.
- Resource IDs are saved in `.sre-state.json` and reused, so restarting the app creates nothing new.
- `python cleanup.py` removes only the resources in your own state file. Try `--dry-run` first.

A shared key is still a shared key. Anyone holding it can read or delete anything it can reach. Organisers: create the key in a workspace used only for the workshop, set a spend limit, and delete the key afterwards.

Every agent runs on `claude-opus-5-5`. Each agent has its own model, so you can change the commander and the investigators separately in `.env` with `SRE_COMMANDER_MODEL` and `SRE_INVESTIGATOR_MODEL`. `claude-haiku-5-5` investigators are faster and cheaper, which helps when a room shares one key's rate limit.

## What this teaches

- **Agents, environments, sessions, events**: the four core Managed Agents resources
- **Skills**: a folder of instructions the agent loads on demand, published as versions
- **Custom tools**: the agent in the cloud calls functions on your laptop over the event stream
- **Multiagent**: a coordinator with a roster of agents, each running as a thread
- **Memory stores**: persistent folders mounted into the session, read-only or read-write
- **Sandbox and session outputs**: the agent writes and runs code in its container, and the files it produces are downloaded through the Files API

## Repo layout

```
agent.py            the stubs Claude Code fills in
check.py            headless check of each part against the live API
cleanup.py          removes your cloud resources
CLAUDE.md           instructions Claude Code reads
AGENTS.md           the same instructions, for other coding agents

prompts/            what the commander and investigators are told
skills/             incident-triage-runbook, postmortem-report
memory-seed/        what the team already knows

provided.py         prompts, tool schemas, chat UI
state.py            your handle and saved resource IDs
solutions/agent.py  reference implementation
app.py, pages/      the dashboard
data/               log, metrics, deploys and diff fixtures
ui.py, assets/      styling
```

Tested with `anthropic==0.116.0` and `streamlit==1.46.1`, which `requirements.txt` pins.

## License

Apache 2.0. See [`LICENSE`](../LICENSE).
